# Deepgram <> Claude Cookbooks

[Deepgram](https://deepgram.com/) is a foundational AI company providing the speech-to-text, text-to-speech, text-to-text and language intelligence capabilities you need to make your data readable and actionable by human or machines.

* The [Pre-Recorded Audio Notebook](./prerecorded_audio.ipynb) allows you to transcribe pre-recorded audio using Deepgram.

# More about Deepgram

Here are some of our favorite resources for getting started:
- [API Playground](https://playground.deepgram.com/)
- [Starter Apps](https://github.com/deepgram-starters)
- [Python SDK](https://github.com/deepgram/deepgram-python-sdk)
- [Node SDK](https://github.com/deepgram/deepgram-node-sdk)
- [.NET SDK](https://github.com/deepgram/deepgram-dotnet-sdk)
- [Go SDK](https://github.com/deepgram/deepgram-go-sdk)
- [Documentation](https://developers.deepgram.com/documentation/)
- [Blog posts](https://deepgram.com/learn)

 # Our Community

Do you have a question, comment, or want to connect? Head over to our [Github Discussions](https://github.com/orgs/deepgram/discussions) or join us on [Discord](https://discord.com/invite/xWRaCDBtW4).


# Get Started

If you're ready to get started using Deepgram, head over to the [Deepgram Console](https://console.deepgram.com/signup) to get your free API key and free credits and start building with our powerful speech, text and intelligence [APIs](https://developers.deepgram.com/reference/).

